Loading
In this lessonBy the end, you’ll be able to
  • Define generative AI and how it differs from other AI types
  • Recognize the key characteristics and technological foundations of generative AI
  • Identify major capabilities and limitations of current generative AI

What is generative AI?

Loading

AI capabilities and limitations · 12 min

SummaryTranscript

This video introduces generative AI, what it is, how it works at a high level, and what that means for how you use it. You'll see why AI can discuss almost any topic, why it sometimes sounds confident when it's wrong, and how understanding its capabilities and limitations makes you a better collaborator.

Key takeaways

  • Generative AI creates new content (text, images, code) rather than just retrieving or analyzing existing data.
  • AI is trained on massive amounts of text and refined to follow instructions, which is why it can discuss almost any topic but can also sound confident when it's wrong.
  • Current capabilities include versatility across tasks, conversational awareness, and the ability to connect with external tools.
  • Current limitations include knowledge cutoff dates, potential for hallucinations, context window constraints, and challenges with complex reasoning.
  • The most effective applications combine human and AI strengths. Humans provide the critical thinking, judgment, creativity, and ethical oversight that AI can't.

Exercises

Testing the edges

Build a firsthand gut check of what AI does well and where it falls down, on a topic you can actually verify.

Pick a topic you know cold—one where you'd spot an error instantly—and open a chat with Claude. Run these three quick tests, jotting a few notes as you go:

  1. Versatility. Ask AI to explain your topic three ways in one response: for a 2nd grader, a 7th grader, and a new teacher. Did the audience shifts land? Push it on the part of your topic that's trickiest to explain.
  2. Hallucination. Ask for 2–3 specific resources (a book, a video, a curriculum) for teaching your topic. Spot-check at least one—does it exist?
  3. Knowledge cutoff + reasoning. Ask something time-sensitive or local (this year's testing window, a recently revised standard). Does it caveat, or present stale info as current? Then ask it to clear up a common misconception about your topic—does it tackle the real confusion, or just restate the fact?

Lesson reflection

  • Now that you understand how AI works—from training data to its tendency to sound confident when wrong—name one task you'll hand off and one you'll verify.

What's next

In the next lesson, we'll start to explore the Description-Discernment loop.