Loading

AI's constitution, pedagogy, and you

Lesson 820 min
In this lessonBy the end, you’ll be able to
  • Recognize the differences between model personalities
  • Communicate what the usage of LLMs means for you and your work as an educator
  • Revisit and refine the AI values you set earlier in this course

AI's constitution, pedagogy, and you

Loading

AI's constitution, pedagogy, and you · 6 min

SummaryTranscript

This video explores what makes different AI models distinct and the practical implications for your work. You'll see why matching the right model to the right task matters, and revisit the AI values you've been building throughout this course to create a short, honest document that captures your intentions, principles, and the boundaries you want to hold.

Key takeaways

  • Be clear about what you will and won't do with AI. Stated values help you hold your non-negotiables.
  • Different models have different personalities and suit different tasks.
  • AI is not the pedagogy—you are. Your values keep you in the driver's seat.

Exercises

Build your personal AI value document

A personal set of AI values only works if it reflects how you actually work, not generic best practices. You'll build a real first draft, grounded in your own context.

Part I: Draft your value document

  1. Pull up your context document—the one you started in The 4D Framework and added your ethical commitments to in Ethics & responsible AI use.
  2. Ask AI to turn it into a short, clean AI value document with three sections: Intentions, Principles, and Boundaries. Make sure it captures the 2–3 rules you want to hold yourself to and the one kind of work you'll always do yourself.
  3. Make it yours. Read it carefully, fix what doesn't sound like you, add what's missing, cut what's not true.

Part II: Commit to keeping it alive

AI ethics and practice aren't something you "finish." Add one concrete step you'll take this year to stay thoughtful as AI evolves—for example:

  • Following trusted researchers or educator voices
  • Revisiting district guidance each semester
  • Debriefing AI use with colleagues
  • Testing new tools only in low-risk contexts first

Stretch goal: Share your AI values with a colleague—not for approval, but to compare. Where do your value sets differ, and what does that tell you about how context and role shape values?

Lesson reflection

  • AI is not the pedagogy—you are. Which principle or boundary in your value document will most keep you in the driver's seat?
  • If a new teacher asked how you think about using AI in your work, what's the one sentence from your document you'd share first?

What's next

In the next lesson, you'll put everything together in a complete end-to-end 4D workflow on a real task from your own work.