Loading
In this lessonBy the end, you’ll be able to
  • Use Description skills to guide AI in creating differentiated instructional materials
  • Use Discernment skills to evaluate AI-generated materials for accuracy, reading level, and alignment to your learning objectives

Creating high quality AI outputs in your teaching practice

Loading

Creating high quality AI outputs · 10 min

SummaryTranscript

This video walks through the Description-Discernment loop. You'll watch Ms. Okafor, a 7th grade science teacher, use AI to draft a differentiated informational text for a wide range of readers, then apply her content expertise to evaluate and revise what AI produces. You'll see how specific context, iterative feedback, and pedagogical judgment turn a generic AI draft into something that actually fits a real classroom.

The Description ↔ Discernment loop

Fluent AI use happens in a tight loop: you describe what you want, the model responds, you discern what's useful, and you describe again, sharper this time.

DescriptionCommunicate the vision so the model can act on it.
DiscernmentJudge what came back, and feed that judgment forward.
Describe what good looks like. Clear, specific prompting that turns your vision into terms the model can act on.
PromptInner LoopRefine
Judge what came back. Judge what comes back—quality, relevance, bias—so your next prompt is sharper.
Quick check

Up front, you tell AI your students read below grade level and need key vocabulary defined in context. Which move is that?

Key takeaways

  • Effective Description provides specific context. The more you share about you, your students' needs, and your teaching habits, the better.
  • Discernment isn't optional. Evaluate outputs when accuracy matters—flag claims to verify or ask for citations.
  • The loop is iterative. Your first prompt rarely nails it; refine using what each response teaches you.
  • AI accelerates, but doesn't replace expertise. You're still the decision-maker.
  • Upload past materials. Your unit plans, rubrics, or strong examples help AI match your voice and rigor.

Exercises

Differentiated materials challenge

Apply Description and Discernment to create a piece of differentiated instructional material for a real upcoming lesson, just like Ms. Okafor did.

Part I: Describe

  1. Pick something you'll actually use and need—some ideas: a read-aloud with discussion questions, a leveled text, a math station, a visual support, a practice set, a center activity.
  2. Draft a Description prompt that names the standard or learning target it supports, the range of learners in your room, at least one specific accommodation need, and what students will do with it.

Part II: Discern

  1. Share your prompt with an AI tool and review the output against Ms. Okafor's Discernment checklist:
    • Is the content accurate for your subject area?
    • Did it land at the right level for your learners, with key vocabulary or concepts introduced and supported?
    • Does it support what students will do with it and where the lesson needs to go?
    • Would anything land badly with your specific students?
  2. Write one concrete revision prompt (not "make it better," but e.g. "shorten the steps in the center directions and add a picture cue for each one"), submit it, and compare the revision to the original.

Stretch goal: Build your revised material into a student-facing-quality product (lesson guide, center, project, worksheet) with clear directions, objectives, scaffolds, and a check for understanding—running the Description-Discernment loop until it's something you'd stand behind.

Lesson reflection

  • How did giving AI rich context about your students and goals change its output, compared to a generic request?
  • What's one discernment check you'll always run before putting an AI-made material in front of students?

What's next

In the next lesson, we'll put Delegation and Diligence into practice with a data-analysis scenario. This includes how to decide what AI should touch, how to protect student information, and how to validate results before you trust them.