Loading
In this lessonBy the end, you’ll be able to
  • Apply Delegation and Diligence to decisions about student data
  • Reflect on your values and identify the ethical concerns that matter most to you
  • Draft personal ethical commitments for AI use in your practice

Ethics & AI

Loading

Ethics & responsible AI use · 10 min

SummaryTranscript

This video walks through the Delegation-Diligence loop. You'll watch Ms. Okafor, a 7th grade science teacher, use AI to help her work with data and improve her instruction. You'll see how validation and careful handling of student data can ensure AI is being used in a responsible and ethical manner.

The Delegation ↔ Diligence loop

The outer loop frames every AI interaction: you decide upfront what's right to hand off: the right task, the right tool, the right data. Afterward you take responsibility for what comes back.

DelegationDecide what's worth handing to AI in the first place.
DiligenceVerify, attribute, and own the final product.
Decide what's right to hand off. Decide upfront: the right task, tool, and data to bring to AI—and what stays with you.
Hand offOuter loopValidate
Own what comes back. Verify against what you know, be transparent about AI's role, and stand behind the result.
Quick check

You decide which parts of your data work are safe to hand to AI, and which must stay with you. Which move is that?

Key takeaways

  • Data protections like FERPA apply to AI tools. Use only district-approved tools for anything with student information.
  • Responsible AI use takes pedagogical judgment. You'll navigate gray areas policy doesn't cover.
  • Your values already guide your teaching. Connect them to AI: decide what you won't delegate and what "useful" means.
  • Ethical AI use is continuous. Revisit your commitments as students, context, and tools change.

Exercises

Articulate your ethical line as an educator

Using AI responsibly isn't just about following rules; it's about ethical judgment in the gray areas where policy gives no clear answer. Name the concerns that matter most to you and turn them into commitments you can keep.

Part I: Name the ethical tensions

Thinking about your role as an educator and the students you serve, choose one or two concerns below—or something else—that feel most important, or most unresolved, for you right now, and jot a quick note on why it matters in your context.

  • Dependency: When might reliance on AI replace thinking students need to do themselves?
  • De-socialization: When could AI displace human interaction, collaboration, or relationship-building?
  • Bias: When might AI reinforce narrow perspectives, stereotypes, or existing inequities?
  • Student agency: Who controls how AI is used: the student, the educator, or the system?
  • Equity of access: Who benefits from AI, and who may be excluded due to access or resources?
  • Environmental impact: How does the energy use, compute demand, or scale of AI systems factor into your ethical decisions?

Part II: Draft your ethical commitments

Turn the tension(s) you named into commitments and add them to your context document from The 4D Framework lesson. Keeping your chosen concern(s) in mind, complete these in your own words:

  1. To protect against that concern, I will not delegate decisions related to: (e.g., final judgment, relational feedback, high-stakes evaluation)
  2. AI is useful in my practice when it helps me or my students (e.g., practice, explore ideas, get unstuck)—without worsening the tension I named.
  3. When I'm unsure whether an AI use is ethical, I will: (e.g., pause, consult a colleague, review district guidance, pilot cautiously)

You've just drafted a personal ethical stance, something no tool can do for you. Revisit it as your students, context, and tools change.

Lesson reflection

  • What's one concrete change you'll make to how you handle data with AI—and which tools are actually approved for it?
  • Think about the data work you do most regularly: analyzing student performance, reviewing attendance, interpreting survey results. Where in that process do you think AI could genuinely help, and where do you think human judgment is too important to hand off?

What's next

In the next lesson, we'll explore how different AI models differ and you'll build a personal AI value document: the intentions, principles, and boundaries that define how you work with AI.