Loading

This course is the result of a partnership between Anthropic and Teach For America, drawing on research with pK–12 educators about their actual needs, concerns, and aspirations for AI adoption.

Teach For AmericaAnthropic

About Teach For America

Teach For America is a leadership development organization for those who want to co-create a more just world alongside young people in their communities. Their mission is to find, develop, and support extraordinary leaders to transform education and expand opportunity for all children. With a network of over 72,000 alumni, Teach For America works to ensure every child has the foundation to learn, lead, and thrive.

Course Development Process

Teach For America played a central role in shaping this course by contributing real classroom examples, applying pedagogical expertise to ensure the material reflects how educators actually teach and learn, and piloting exercises directly with teachers to gather concrete feedback. This partnership reflects a shared commitment to expanding AI Fluency and empowering educators to use AI effectively, efficiently, ethically, and safely in their teaching practice.