Loading
In this lessonBy the end, you’ll be able to
  • Explain how the AI Fluency Framework (4Ds) can be applied to your work
  • Define each of the 4Ds: Delegation, Description, Discernment, and Diligence

Introducing the 4D Framework for AI Fluency

Loading

Introducing the 4D Framework for AI Fluency · 7 min

SummaryTranscript

This video introduces the 4D Framework: Delegation, Description, Discernment, and Diligence, and explains how each competency applies to the daily work of pk–12 educators. You'll see how the framework maps to tasks you already do, from lesson planning to parent communication.

Key takeaways

  • The Delegation-Diligence loop guides higher-level decisions about when to use AI.
    • Delegation involves deciding what work should be done by humans versus AI.
    • Diligence means taking responsibility for how you use AI.
  • The Description-Discernment loop guides effective day-to-day interactions.
    • Description is how you communicate effectively with AI systems.
    • Discernment means critically evaluating AI's work.
  • You already do this. Description is very similar to the skills used in lesson planning (defining outputs, steps, success criteria). Discernment is very similar to evaluating student work and curriculum materials. These skills transfer directly, just with a new collaborator.

Exercises

Build your context document

You'll use this document to give AI context about you throughout the course, expanding it as you learn how you want to use AI in your practice. It starts with what matters most: your values.

  1. Start with your values (5 min, in your own notes). Your teaching—and your judgment about AI—is grounded in what you value. Jot down:
    • What you most want students to become because of your teaching (e.g., independent thinkers, collaborators, ethical decision-makers, confident learners).
    • Your most ambitious goal for your classroom.
    • Which of those goals could be undermined if AI is used carelessly.
    • One way AI might free up your time for higher-impact work.
  2. Open a conversation with AI. Tell it you're an educator building a context document for future AI collaborations, share your notes from step 1, and ask it to interview you about your role, your students, your constraints, your goals, and the values you want guiding your AI use. Keep it conversational, and don't include any student-identifying details.
  3. Ask AI to synthesize. Have it create a short, reusable context document that leads with your core values, then your role, students, and goals. Review it, fix what's wrong, and save it where you'll find it again—you'll reuse and expand it throughout the course.
  4. Tag it to the 4Ds. Skim your finished document and mark which of your values, concerns, or goals map to Delegation, Description, Discernment, or Diligence.

Lesson reflection

  • Were you surprised by which competency showed up most in your document? What does that tell you about your current relationship with AI?
  • The 4Ds build on skills you already use as a teacher. Which comes most naturally, and which will take the most intention with AI?

What's next

In the next lesson, we'll dive deeper into AI's capabilities and limits to establish a foundation for the remaining lessons.