Tying it all together
Tying it all together · 8 min
This video walks through a complete end-to-end 4D workflow on a real teaching task, showing how Delegation, Description, Discernment, and Diligence play out dynamically in practice, adjusting and course-correcting the way real work actually does. You'll see what it looks like when an educator stays in the driver's seat, deciding what AI touches, shaping how it responds, evaluating what comes back, and taking full ownership of the final output. By the end, the four Ds won't feel like a framework you're following. They'll feel like how you work.
Key takeaways
- The full 4D workflow can be applied to the work you do every day.
- You belong in the loop. The work isn't "done" when the AI finishes.
- The skill you build here is owning the process, not the output.
- The 4Ds become invisible when they're used well.
Exercises
End-to-end 4D workflow
You've practiced each of the four Ds separately. Now put them together on a real task from your own work. The goal: a completed, usable output you own, and a record of how you got there.
Part I: Choose your task (in your own notes)
Pick a substantive, real task from your own work—due in the next week or two—that AI might genuinely help with. Before you start, note what "done" looks like, which parts AI can help with and which stay yours, and confirm you've stripped any student, staff, or personnel data and picked an appropriate tool.
Part II: Run the full workflow
Work through the task with AI, taking notes as you go:
- What did you ask AI to do, and how did you frame it? Did you revise your prompt?
- What did the output get right? What was wrong, thin, or missing?
- What did you keep, change, or throw out—and why?
- What did you add that only you could provide?
- Would you put your name on the final output? Do you need to be transparent with anyone about how it was produced?
Part III: Debrief (in your own notes)
With a completed output in hand, reflect:
- How did each competency—Delegation, Description, Discernment, Diligence—play out? Where did you loop back or change course?
- Which Part II question did you write the most about, and which felt hardest? What does that tell you about where your instincts are strongest, and where you still have room to grow?
Bring your log to a colleague and debrief—not to compare outputs, but to share processes.
Lesson reflection
- Looking back at the full workflow you just ran: where did the process feel natural, and where did it still feel effortful or uncertain? What does that tell you about where you still want to grow?
- At the start of this course, how would you have described your relationship to AI tools? How would you describe it now, and what specifically changed?
What's next
In the next lesson, we'll close out the course with a final build exercise and resources for continuing your practice.